Projects can now message each other
You can now let one project message your other projects, in beta on Pro, Max, and Ultra plans.

New features and improvements across Claude.
You can now let one project message your other projects, in beta on Pro, Max, and Ultra plans.

Project tags is now generally available for eligible Claude Enterprise organizations, so you can tag projects, chats, and sessions with codes your organization already uses and see most of their spend by tag.
You can now move your own chats into your private projects, in beta on Pro, Max, and Ultra plans.
The new Projects, where Claude runs related work as parallel threads, is now in beta on Team and Enterprise plans.

In beta, you can share a thread from a personal project by link, and signed-in viewers can read it.
Tag projects with your charge codes or client-matter numbers and see most project spend grouped by tag. In beta.
Describe what needs to get done and Claude manages the work: it scopes, runs parallel threads, reviews, and assembles.
Claude Enterprise organizations can now share skills with a whole group, once an admin turns on group sharing for skills and allows sharing with that group.