Claude for Google Workspace™ (beta)

Expertise in every app

Put Claude to work in Google Docs, Sheets, and Slides, or work on your files directly in Claude. Draft, analyze, and build in the file you have open. Accept or edit any change.

Claude for Google Docs

Draft from scratch, tighten wording and structure, and review changes as a suggestion you apply or dismiss.

Claude for Google Sheets

Build financial models, analyze your data, and pull in live numbers from your data sources.

Claude for Google Slides

Build slides from your slides layout, edit what you've selected, and flag overlapping elements.

Review your edits

See suggested edits in Docs, highlighted cells in Sheets, and new slides before you accept them. You stay in control of what changes.

Keep your formatting

Claude builds from your deck's theme, follows your heading styles, and leaves surrounding formatting intact.

Admin controls, built in

Claude sees your open file and any connectors you turn on. With Google’s Sheets permission, it can also read, change, and delete any spreadsheet you can open. Workspace admins can control who installs it.

Bring in your tools

Pull context from your other tools into the sidebar with connectors

Turn workflows into skills

When a process works, save it as a skill. Your team runs it the same way in Docs, Sheets, and Slides.

Set your preferences

Tell Claude how you build a model or draft a memo. It works that way next time.

Bring in reference files

Drop a PDF, CSV, or Office file into the sidebar. Claude reads it alongside your open file.

Claude for Google Workspace is an add-on to use Claude in Google Slides, Google Docs, and Google Sheets that allows you to bring in Claude to Google Workspace apps, or you can use your files directly in Claude.

If your organization uses both suites, the sidebar will feel familiar. Claude for Google Workspace covers Docs, Sheets, and Slides, and Claude for Microsoft 365 covers Excel, PowerPoint, Word, and Outlook. Teams can use Claude in whichever suite they work in.

You can install Claude from the Google Workspace Marketplace, or your Google Workspace admin can deploy it to your domain or selected groups from the Google Admin console. Once it’s installed, open a file and choose Extensions, then Claude, then Open Claude.

Claude can read the file you open it in, including any text, cells, or slides you’ve selected, plus connectors your organization has enabled. Its access matches your existing Google sharing permissions, so it only reaches what you already can. With Google’s Sheets permission, it can also read, change, and delete any spreadsheet you can open.

For consumer plans, your data is handled according to our Privacy Policy.

For teams and enterprise plans, your data is handled according to our Commercial Terms and DPA.

See Use Claude for Google Workspace in the Help Center, or contact your Anthropic account team.

Google Workspace, Google Docs, Google Sheets, and Google Slides are trademarks of Google LLC.