Claude for Microsoft 365

Work without the window shuffle

Claude works inside Excel, PowerPoint, Word, and Outlook. Start in your inbox, end in the deck. It remembers everything in between.

Claude for Excel

Ask about any cell, update assumptions without breaking formulas, and build models from scratch.

Claude for PowerPoint

Build slides in your template, edit what you've selected, and generate native charts and diagrams.

Claude for Word

Edit with tracked changes, respond to comment threads, and update content using company styles.

Claude for Outlook

Triage your inbox in one prompt, draft replies that wait for you to send, and find time across calendars.

Turn an email into a deliverable

Triage email, open the brief in Word, build the model in Excel, make the PowerPoint deck, draft the review invite. Context carries across each step.

Clear your inbox before the meeting

Ask Claude what needs your attention, get replies drafted for a few quick wins, and open the brief from your inbox. The context comes with it into Word.

Build a model from a brief

Ask Claude to build the model behind your Word brief. It opens Excel, pulls the numbers from the doc, and builds real formulas across multiple tabs.

Draft in your template

Point Claude at a brief, a dataset, or a thread. It drafts sections in your heading styles, populates tables in place, and keeps your numbering intact.

Every edit is reviewable

Tracked changes in Word, highlighted cells in Excel, drafts that wait in Outlook. Nothing goes out or gets saved until you say so.

Your templates and formatting

Claude uses your rules, whether for slide masters, heading styles, formula structures, or numbering so you stay on brand.

Enterprise security, built in

Sign in with a Claude account, or connect through your existing cloud provider. Works within your existing compliance framework.

One conversation across all your apps

Context carries from Outlook to Word to Excel to PowerPoint. Change one thing, and every open file catches up.

Deploy through your preferred cloud

Connect through Microsoft Foundry, Amazon Bedrock, or Gemini Enterprise Agent Platform credentials.

Bring any document into the conversation

Drop a PDF or doc into any sidebar. Claude reads it alongside your open file and references it in other apps.

Turn workflows into Skills

When a process is right, save it as a skill. The team can use it the same way in all four apps.

Type or talk, whichever is faster

Use dictation to talk to Claude in a sidebar instead of typing.

Access connectors

Pull context from outside sources directly from the sidebar.

Claude for Excel, PowerPoint, Word, and Outlook are generally available on all paid Claude plans.

Yes. Claude for Microsoft 365 is available on Amazon Bedrock, Gemini Enterprise Agent Platform, and Microsoft Foundry.

Yes. Claude inherits your heading styles, slide masters, formula conventions, and numbering. Edit one section without disturbing the rest.

No. Drafts and calendar invites open in Outlook's native compose form and wait for you to click send.