Claude in Chrome
A helping hand across all your tabs
Claude in Chrome reads the page you’re signed in to, then clicks, types, and fills forms while you decide what happens next.
Available on all paid plans. Not on a paid plan? Upgrade now
No more copying, pasting, and switching tabs.
From browser research to finished deliverables
Pair Claude in Chrome with Claude Cowork to turn web research into polished content. Chrome navigates and gathers information, Claude Cowork produces Excel models, comparison decks, and reports without having to copy and paste.
Works with Claude Code
Connect development workflows to Chrome for a partner that tests and iterates with you.
Uses your everyday tools
Bring Claude into your workflow to make apps work better, without leaving the browser.
Runs tasks in the background
Start a workflow and move on. Claude completes tasks while you focus elsewhere.
Pull metrics from analytics dashboards
Claude can navigate your analytics dashboard, extract the numbers you need, and compile them into a summary. No exports, no tab-switching, no manual copying.
Organize files in Google Drive
Claude can sort through your Drive, create a folder structure, move files where they belong, and flag duplicates and old files for you to review. You approve the changes instead of doing the sorting yourself.
Prepare and plan from your calendar
Claude can read your calendar, pull context from email threads, flag which meetings you need to prepare for, and book rooms if they’re missing. Run it every evening and start each day knowing what's coming.
Research competitors, get a comparison deck
Claude in Chrome visits competitor sites and pulls pricing, features, and positioning. Claude Cowork compiles everything into a formatted PowerPoint ready for your next strategy meeting.
Log sales calls to your CRM
Claude can read your calendar, match attendees to Salesforce contacts, and draft activity logs for each call. You add notes and approve before anything gets created.
Clean up promotional emails
Claude can scan through your inbox, identify marketing emails, newsletters, and automated notifications, then present them as a list for you to review before deleting in bulk.

Reach the web that has no API
Access internal tools, legacy portals, admin consoles, and invoice systems. Claude works with the logins you have, on the tab in front of you. Drag more tabs into Claude’s tab group and Claude works across all of them.

Your whole setup, in the side panel
The side panel now runs a full Claude Cowork session. The skills, plugins, and connectors you've already built are there, with nothing to set up in the browser.

Your session follows you
Every conversation saves to your history. Sessions live with your account, not the machine, so you can start in Chrome and pick it up on desktop or mobile without needing to re-explain. A skill you save in the panel runs from any surface too.

Three ways to access the extension
Access Claude in Chrome through the side panel when the work is on the page in front of you and nothing else needs to be open, in Claude Cowork when the browser is one step in a longer job, or in Claude Code when you’re building the site you’re testing.




Hidden instructions on a page can try to redirect Claude’s actions. Though Claude in Chrome has built-in defenses that have been tested against real attacks, we recommend the habits below as a best practice.
What we built
Automatically approve actions with guardrails
If you choose to, Claude can work through a task without asking you to approve each step. Before it acts on a page, a separate safety check reviews the action for risk and for instructions hidden by the site. It will surface to you if anything seems off.
Give permissions, site by site
If you prefer more control, switch to Permissions Mode. You grant access one site at a time.
Claude stops before taking sensitive actions
Purchases, financial actions, and other one-way doors wait for you.
Admins decide for the organization
On Team and Enterprise, admins turn the extension on or off org-wide and set site allowlists and blocklists.
What we recommend
Don’t use on sensitive workflows
Skip banking, health records, and anything with credentials you wouldn't share. Start with workflows you already know well.
Review Claude prompts
Claude asks before financial, personal, or work-critical actions. Review its prompts carefully.
Watch for unusual behavior
Some sites hide instructions that override yours. Our classifiers provide a defense, but if Claude acts unexpectedly, pause and review.
Tell us when something looks wrong
Report issues through the feedback options. It’s how we catch attacks we haven’t seen.
Claude Cowork now includes its own built-in browser — nothing to install, and fully separate from your own browsing. If you're new to browser use, Claude uses the built-in browser by default. If you already use Claude in Chrome, that stays your default and Claude keeps working in your browser, where you're already signed in. Switch anytime in Settings → Cowork → Preferred browser.
Avoid financial transactions, password management, or anything involving sensitive personal data. Start with trusted sites and familiar workflows where you're comfortable having Claude take actions. Make sure your use complies with our acceptable use policy. Learn more.
Browser AI faces unique security risks, like prompt injection attacks, where malicious actors might try to trick Claude into unintended actions, such as sharing your bank information or deleting important files. While we’ve implemented protections, they aren’t foolproof. Attack vectors are constantly evolving and Claude may hallucinate, leading to actions that you did not intend. We’ve shared our testing results, including possible attack scenarios, so you can make informed decisions, and strongly encourage you to read about the risks (opens in new tab) before using this product. Read blog post. (opens in new tab)
On its own, Claude in Chrome helps you navigate, extract information, and take actions in your browser. Paired with Claude Cowork, Chrome becomes the research layer for larger tasks. Claude gathers information from the web, then Claude Cowork produces finished files like Excel workbooks, PowerPoint decks, and formatted reports. Both remain available in Cowork. Claude uses the built-in browser by default unless you already use Claude in Chrome; you can pick your default in Settings → Cowork → Preferred browser.
This is a Google extension. The use of information received from Google APIs will adhere to the Chrome Web Store User Data Policy, including the Limited Use requirements.