Join us for a day of hands-on workshops, live demos of new capabilities, and conversations with the teams behind Claude. Watch live from anywhere, or apply for an in-person seat in San Francisco, London, or Tokyo.

San Francisco May 06
London May 19
Tokyo June 10

In-person applications are now closed. Applicants will be notified of their status in early April.

Demand for Code with Claude outpaced the room — so we extended.

A second event just for independent developers and early-stage founders: founder stories, builder deep-dives, and laptops-open workshops from our Applied AI team. Code with Claude is where you hear what's new. Extended is where you see it in the wild.

San Francisco May 07
London May 20
Tokyo June 11

Code with Claude is a series of developer events hosted by Anthropic. Join us for a day of hands-on workshops, live demos of new capabilities, and conversations with the teams behind Claude.

Code with Claude is designed for software developers, engineers, and technical leaders who are building with AI. Whether you're just getting started with Claude or are an experienced builder, you'll find sessions tailored to your level.

Space is limited. Applications are now closed and accepted attendees will be notified via email in early April.

Yes, the San Francisco (May 6), London (19 May) and Tokyo (10 June) events will be livestreamed. Register now for access and we'll send you details closer to the event.

No, both in-person attendance and the livestream access are free.