Where problem solvers think together
Get involved in the Claude Community to share solutions, help each other, and push the boundaries of what's possible with AI.
Claude Community Events are hosted globally by Claude Community Ambassadors. Meet others building with Claude, and keep thinking.
- Barcelona | Claude Coworking DayBarcelona, ES
- Kagoshima | Claude MeetupKagoshima, JP
- Sendai | Claude MeetupSendai, JP
- Barcelona | Claude & Coffee (Women in Tech) / Holiday EditionBarcelona, ES
- Claude AI for Creators and Filmmakers Bhopal | Claude WorkshopBhopal, IN
- Fukuoka | Claude Demo NightFukuoka, JP
- Bangalore | Claude for EveryoneBengaluru, IN
- Halifax Workshop | Make More Time To Be Human Using ClaudeHalifax, GB
Build and lead the community you want to see.
Become a Claude Community Ambassador
Build and lead the Claude Community in your city with support from Anthropic.
Join a Claude Campus Program
Lead student-driven AI initiatives with support from Anthropic.
Share projects you've built with Claude to be considered for a feature on Claude's social channels or marketing. Learn more here.
Connect with other builders online to learn and share.
Claude Discord
Real-time help, project sharing, and active discussions with thousands of developers.
Long-form discussions, project showcases, and community knowledge that sticks around.