Customer stories
Skip to storiesOver 140 million customers count on T-Mobile T-Mobile counts on Claude
The world’s top lawyers count on Harvey Harvey counts on Claude
Browse more customer stories
Explore more organizations putting Claude to work. Filter by industry, product, company size or region.
20 stories
Supermetrics lets marketers manage ad campaigns from a conversation with Claude
Pictet turns weeks of work into hours with Claude Code
How Miro’s champions run their week with Claude Cowork
Cyera on making Claude Cowork the front door to 40 tools
Cyera scales agentic AI across 1,500 employees with Claude Enterprise
Advantage Solutions gives frontline managers 70,000 hours back with Claude
How Blank Metal, a lean professional services firm, runs on Claude Cowork
Cox Communications drives a 7x return on AI across its B2B funnel with Claude and Accenture
Cox Communications on scaling Claude across largest privately-held telecom company in US
Quantium scales Claude across Australia’s largest enterprises
Juno helps people with chronic illness find patterns in their symptoms with Claude
HubSpot product and marketing leaders on scaling Claude Cowork
How Brainlabs gave 1k+ marketers at its media agency an AI coworker with Claude Cowork and skills
How Satispay’s engineers write 75% of their code with Claude
How Jamf reached 89% active usage in eight weeks with Claude Enterprise in AWS Marketplace
Count on Claude
Hear from the teams who choose Claude for the work they have to get right.


