Think, hand off tasks, and code, all in one place.

Access all of Claude on desktop and mobile.

Mobile

Take Claude anywhere. Pair with the desktop app.

Claude Duet

A proactive AI agent for work.

Bring Claude to your workflow.

Start a thought here, finish anywhere. Claude remembers across your phone, desktop, and the web.

Hand a task to your desktop

Pair the desktop and mobile apps. Share a task on your phone and Claude can get started in Cowork.

Kick off a coding task from your phone

Use Remote Control on mobile to send tasks from your phone to the Claude Code CLI. Access your local dev environment or files.

Start a thought here, finish anywhere. Claude remembers across your phone, desktop, and the web.

Hand a task to your desktop

Pair the desktop and mobile apps. Share a task from your phone and Claude can get started in Cowork.

Kick off a coding task from your phone

Use Remote Control on mobile to send tasks from your phone to the Claude Code CLI. Access your local dev environment or files.

No. Claude apps are available to all plan types: Free, Pro, Max, Ultra, Team, and Enterprise. Some features are only available to paid plans.

The desktop app is always accessible from your dock and includes quick entry for instant access from anywhere in your system. You also get desktop extensions to connect Claude with your local tools and files.

Your conversations, projects, memory, and preferences sync across all devices when you’re signed in. In Claude Cowork, local sessions stay on-device.

Connectors allow Claude to work with tools like your apps and databases. Web-based connectors like Google Drive and Slack work wherever you’re using Claude—web, desktop, or mobile. On mobile, Claude can also connect to device-specific apps like Maps and iMessage. The desktop app also supports desktop extensions, which are locally installed and provide access to your local file systems, browsers, and native applications.

Claude in Chrome is included as a connector and is ready to use when you enable it. Turn it on in any conversation and Claude can navigate, click, and fill forms in your browser from the Desktop app. Start a task without switching windows. Learn more about Claude in Chrome.

Yes. Claude Code runs directly in the desktop app. You can preview running servers, review local code changes, and monitor pull request status without leaving the app. Your work moves with you. Bring a CLI conversation into the desktop app with /desktop, or continue from the web or your phone. Learn more about Claude Code (opens in new tab).

Claude desktop app supports standard enterprise deployment with MSIX installers (Windows) and PKG installers (Mac). You can control version updates to test and approve on your timeline, get automatic SSO authentication for managed devices, and pre-approve which desktop extensions your team can access.

Visit our Help Center for setup guides, troubleshooting, and system requirements.

Claude Desktop for Linux is in beta and supports Ubuntu and Debian (x64 and arm64). Support for additional distributions is coming in the future.

Chat is available on all plans, including Free. Claude Code and Claude Cowork are available on Pro, Max, Ultra, Team, and Enterprise.

Most are. Claude Code, Claude Cowork, and Chat are all available at launch. Computer Use is not yet available on Linux, and is coming soon. Dictation is also not available in this release. The Quick Entry global hotkey works on X11; on native Wayland it requires the desktop's GlobalShortcuts portal.

Claude Science access is now in Claude. Learn how to add your projects.