Switch to Claude without starting over
Bring your preferences and context from other AI providers to Claude. With one copy-paste, Claude updates its memory and picks up right where you left off.
Import what matters in under a minute
You’ve spent months teaching another AI how you work. That context shouldn’t disappear because you want to try something new. Claude can import what matters, so your first conversation feels like your hundredth.
Step 1
Copy and paste the provided prompt into a chat with any AI provider. It’s written specifically to help you get all of your context in one chat.
Step 2
Copy and paste the results into Claude’s memory settings. That’s it! Claude will update its memory and you’re good to go.

Memory that understands how you work
Claude learns your preferences across conversations, keeps project context separate so nothing bleeds together, and lets you see and edit everything it remembers.

Your AI should know you from day one
You can try Claude on the free plan, import your memory when you’re ready, and see for yourself.