Claude Marketplace
Everything teams need to
add — browse plugins, buy — explore agents and products, and scale — find service partners
with Claude
Add plugins
Connect your apps, data and tools to Claude.
Buy agents and products
Purchase Claude-powered software from our partners.
Scale with service partners
Bring in certified experts to help you implement and scale Claude.
Add the apps, data and tools your teams use every day.
Most popular
The plugins teams reach for first.
- Google DriveSearch, read, and upload files instantly
- GmailDraft replies, summarize threads, & search your inbox
- Google CalendarManage your schedule and coordinate meetings effortlessly
- Microsoft 365Access SharePoint, OneDrive, Outlook, and Teams directly in Claude
- CanvaSearch, create, autofill, and export Canva designs
- SlackSend messages, create canvases, and fetch Slack data
- NotionConnect your Notion workspace to search, update, and power workflows across tools
- AtlassianSearch, read and update Jira, Confluence, Bitbucket, Loom and other Atlassian apps with your existing Atlassian permissions.
- FigmaGenerate diagrams and better code from Figma context
- SupabaseManage databases, authentication, and storage
Trending now
Fast-growing plugins this week.
- GoonyPlans your whole week (classes, deadlines, gym, shifts, plans with friends) right from your chat with Claude.
Salesforce in Claude
Bring Salesforce data and intelligence into every conversation.
Legal, finance, and engineering tools powered by Claude, that can count toward your existing Anthropic commitment.

Grok Build
Build your AI software factory with the platform trusted by the world’s most demanding engineering organizations.
Datadog Agent Observability
Ship and run production-grade AI agents with confidence across your entire app stack.
Checkmarx
Find, prioritize, and fix vulnerabilities faster, with Claude-powered agents built for security and engineering teams.
Chainguard
Secure your software supply chain with Chainguard, the trusted source for open source, built for engineers and AI agents.
Cyera
Trust everything your AI can see and do. Secure your agents from the data layer up.
Consulting partners and system integrators from the Claude Partner Network to help you build your AI strategy and successfully implement Claude.
Bring it to the Claude Marketplace
Publish a plugin, list an agent or product, or join the partner network.












