Office Hours with Boris Cherny

The best engineering teams are rethinking how they work with AI. Boris Cherny talks with technical leaders to uncover what's changing for their teams, from how they’re building with Claude Code to organization design, and the shifting workflows that come with it.

Office Hours with Boris Cherny

Featuring

  • Praveen Neppalli Naga

    Chief Technology Officer

Uber ships 65,000 diffs a week, and an AI reviewer sees 90% of them. CTO Praveen Neppalli Naga tells Boris Cherny how Uber got there: it started with a few small experiments, had its best engineers coach others, and matched each task to the right Claude model.

“We spent the last 10 years building infrastructure based on human volume. It’s not going to scale for the volume of agent diffs that’s going to follow.”

Praveen Neppalli Naga Chief Technology Officer

Featuring

  • Muralidhar Krishnaprasad

    President and CTO

  • Richard Pack

    Distinguished Architect

Salesforce reached 80 to 90% API coverage across its decades-old products in months instead of a year. CTO Muralidhar Krishnaprasad and Distinguished Architect Richard Pack explain how thousands of engineers now run teams of agents with Claude Code, why they score “effective output” over lines of code, and how guardrails let them ship faster with fewer bugs.

“In a matter of a month or two we could clearly see the output go up 2x, with quality being higher. It’s not 2x more bugs or 2x more issues.”

Muralidhar Krishnaprasad President and CTO

Featuring

  • Mikhail Parakhin

    Chief Technology Officer

Shopify CTO Mikhail Parakhin explains why the real payoff of working with Claude is doing what wasn’t possible before. He talks about finally solving a problem he’s chased for seven years, how Shopify built a prediction system to help merchants be more successful, and his rule for spending on AI: save money on production by using cheaper models and invest in development.

“I came up with a solution to a problem that for seven years I’ve been trying to solve … I cannot solve it without the model, but the model cannot solve it without me either.”

Mikhail Parakhin Chief Technology Officer

Featuring

  • Patrick Collison

    Chief Executive Officer

About 36% of Stripe's pull requests now start as a prompt, with Claude Code doing the work in an isolated dev box. Patrick Collison explains how Stripe keeps five and a half nines of reliability, how one engineer merged 600 AI-written pull requests in six months with a single revert, and why he expects AI to raise the quality of Stripe's code.

“Stripe operates with five and a half nines of reliability. At the same time, we want to be developing and launching new products and features extremely quickly.”

Patrick Collison Chief Executive Officer

Featuring

  • Rahul Sengottuvelu

    Chief Technology Officer

  • Austin Ray

    Staff Software Engineer

Ramp runs agents across its entire engineering lifecycle: writing code, reviewing it, monitoring production, and root-causing incidents. Boris Cherny sat down with CTO Rahul Sengottuvelu and Staff Software Engineer Austin Ray to talk Claude Code setups, loops versus dynamic workflows, and building with future models in mind.

“We’ve tried to build for what comes three to six months down the line, because when you’re building for what's available today, it might already be too late by the time you ship.”

Rahul Sengottuvelu Chief Technology Officer

Featuring

  • Niklas Gustavsson

    Chief Architect and VP of Engineering

At Spotify, employees can describe an idea and have Claude build a working prototype in an hour or two. VP of Engineering Niklas Gustavsson walked us through it.

“I found myself not using an IDE anymore. The way that I was working had completely changed. A change that I had not seen in the 30 years that I’ve been doing this type of work.”

Niklas Gustavsson Chief Architect and VP of Engineering

Featuring

  • Andy Fang

    Co-founder and CTO

DoorDash runs Claude Code across their entire company and recently gave every one of their 4,000 employees access to Cowork. Boris Cherny, who created Claude Code at Anthropic, sat down with DoorDash co-founder Andy Fang to talk about how he’s delivering customer value faster by raising AI fluency across the company.

“It wasn’t until I was using Claude Code that I was shipping production code again. I had a major comeback.”

Andy Fang Co-founder and CTO

Stay tuned