Claude Partner Network

Build the enterprise AI practice your customers are asking for — with the training, technical support, and co-investment to back it up.

Join the network

Apply to the Claude Partner Network.

Partner Portal

Already working with Anthropic? Log in to access resources, templates and playbooks.

Get Claude certified

Check out Anthropic Academy to get Claude certified.




Cloud partners

Many of the world's leading companies access frontier Claude models on AWS, Google Cloud, and Microsoft.

Services and reseller partner directory

Explore our network of services partners and resellers who help businesses buy, deploy and build with Claude.

Powered by Claude directory

See the list of businesses that use Claude to build better, faster, and safer product experiences for their customers.

Plugins

Claude can work with your tools, databases, and applications—and give you more relevant responses. Choose from a variety of plugins, powered by the Model Context Protocol (MCP)