*Usage limits apply. How fast you reach a limit depends on the model you use, how long your chats are, and how large your files are.
‡No 5-hour limit for verified accounts.
§Claude Duet availability depends on your billing country.
Prices shown don’t include applicable tax. Price and plans are subject to change at Anthropic's discretion.
Features and capabilities
| Features | Free | Pro | Max | Ultra |
|---|---|---|---|---|
Chat on web, iOS, Android and Desktop | Yes | Yes | Yes | Yes |
Hand off and schedule tasks | No | Yes | Yes | Yes |
Create Artifacts | Yes | Yes | Yes | Yes |
Claude Data | No | Yes | Yes | Yes |
Claude Design | Yes | Yes | Yes | Yes |
Claude Docs | Yes | Yes | Yes | Yes |
Claude Motion | No | No | No | No |
Claude Sheets | Yes | Yes | Yes | Yes |
Claude Slides | Yes | Yes | Yes | Yes |
Claude Whiteboards | Yes | Yes | Yes | Yes |
Claude Code | No | Yes | Yes | Yes |
New Claude Duet | No | Yes | Yes | Yes |
Claude for Google Workspace (beta) | No | Yes | Yes | Yes |
Claude for Microsoft 365 | No | Yes | Yes | Yes |
Claude for Microsoft Outlook | No | Yes | Yes | Yes |
Claude in Chrome | No | Yes | Yes | Yes |
Claude Science | No | Yes | Yes | Yes |
Claude Tag | No | No | No | No |
Connectors | Yes | Yes | Yes | Yes |
Create and edit files with code execution | Yes | Yes | Yes | Yes |
Desktop extensions | Yes | Yes | Yes | Yes |
Enterprise search | No | No | No | No |
Incognito chats | Yes | Yes | Yes | Yes |
Memory | Yes | Yes | Yes | Yes |
Project sharing and collaboration | No | No | No | No |
Projects | Up to 5 | Yes | Yes | Yes |
Research | No | Yes | Yes | Yes |
Skills | Yes | Yes | Yes | Yes |
User preferences | Yes | Yes | Yes | Yes |
Voice mode | Yes | Yes | Yes | Yes |
Web search | Yes | Yes | Yes | Yes |
Models and usage
| Features | Free | Pro | Max | Ultra |
|---|---|---|---|---|
Limit every 5 hours | Limited | 1x | 5x | No 5-hour limit‡ |
Limit every week | Limited | 1x | 5x | 10x |
Fable | No | Usage credits | 50% of weekly limits* | 50% of weekly limits* |
Opus | No | Yes | Yes | Yes |
Sonnet | Yes | Yes | Yes | Yes |
Haiku | Yes | Yes | Yes | Yes |
Context window | Up to 1M varies by model | Up to 1M varies by model | Up to 1M varies by model | Up to 1M varies by model |
Usage credits | No | Yes | Yes | Yes |
New Monthly API credits† | No | No | $100/month | $200/month |
Priority access at high traffic times | No | No | Yes | Yes |
Organizational level spend controls | No | No | No | No |
Model training | Opt-out | Opt-out | Opt-out | Opt-out |
Security and administration
| Features | Free | Pro | Max | Ultra |
|---|---|---|---|---|
Single sign-on (SSO) and domain capture | No | No | No | No |
Central billing and administration | No | No | No | No |
Admin controls for remote and local connectors | No | No | No | No |
Enterprise deployment for the Claude desktop app | No | No | No | No |
Role-based access | No | No | No | No |
System for Cross-domain Identity Management (SCIM) | No | No | No | No |
Audit logs | No | No | No | No |
Usage analytics | No | No | No | No |
Compliance API | No | No | No | No |
HIPAA-ready offering | No | No | No | No |
Custom data retention controls | No | No | No | No |
Organization wide skills deployment | No | No | No | No |
Payment options
| Features | Free | Pro | Max | Ultra |
|---|---|---|---|---|
Credit card | n/a | Yes | Yes | Yes |
ACH | No | No | No | No |
Invoicing / net terms | No | No | No | No |
Billing cycle | n/a | Monthly and annual | Monthly | Monthly |
Adding seats midterm | n/a | n/a | n/a | n/a |
§Claude Duet availability depends on your billing country.
Usage limits apply. Prices shown don’t include applicable tax. Price and plans are subject to change at Anthropic's discretion.
Features and capabilities
| Features | Team | Enterprise (self-serve) | Enterprise (sales-assisted) |
|---|---|---|---|
Chat on web, iOS, Android and Desktop | Yes | Yes | Yes |
Create Artifacts | Yes | Yes | Yes |
Claude Data | Yes | Yes | Yes |
Claude Design | Yes | Yes | Yes |
Claude Docs | Yes | Yes | Yes |
Claude Motion | Yes | Yes | Yes |
Claude Sheets | Yes | Yes | Yes |
Claude Slides | Yes | Yes | Yes |
Claude Whiteboards | Yes | Yes | Yes |
Claude Code | Yes | Yes | Yes |
New Claude Duet | Yes | Private beta | Private beta |
Claude for Google Workspace (beta) | Yes | Yes | Yes |
Claude for Microsoft 365 | Yes | Yes | Yes |
Claude for Microsoft Outlook | Yes | Yes | Yes |
Claude in Chrome | Yes | Yes | Yes |
Claude Science | Yes | Yes | Yes |
Claude Security | No | Yes | Yes |
Claude Tag | Yes | Yes | Yes |
Connectors | Yes | Yes | Yes |
Create and edit files with code execution | Yes | Yes | Yes |
Desktop extensions | Yes | Yes | Yes |
Enterprise search | Yes | Yes | Yes |
Incognito chats | Yes | Yes | Yes |
Memory | Yes | Yes | Yes |
Project sharing and collaboration | Yes | Yes | Yes |
Projects | Yes | Yes | Yes |
Research | Yes | Yes | Yes |
Skills | Yes | Yes | Yes |
User preferences | Yes | Yes | Yes |
Voice mode | Yes | Yes | Yes |
Web search | Yes | Yes | Yes |
Models and usage
| Features | Team | Enterprise (self-serve) | Enterprise (sales-assisted) |
|---|---|---|---|
Fable | 50% of weekly limits* on premium seats | Yes | Yes |
Opus | Yes | Yes | Yes |
Sonnet | Yes | Yes | Yes |
Haiku | Yes | Yes | Yes |
Context window | Up to 1M varies by model | Up to 1M varies by model | Up to 1M varies by model |
Usage credits | Yes | n/a | n/a |
New Monthly API credits† | Up to $500/month | No | No |
Priority access at high traffic times | Yes | Yes | Yes |
Spend controls | Yes | Yes | Yes |
Model training | None by default | None by default | None by default |
Security and administration
| Features | Team | Enterprise (self-serve) | Enterprise (sales-assisted) |
|---|---|---|---|
Single sign-on (SSO) | Yes | Yes | Yes |
Domain verification | Yes | Yes | Yes |
Restrict org creation | Yes | Yes | Yes |
Migrate accounts using your domains | No | Yes | Yes |
Central billing and administration | Yes | Yes | Yes |
Admin controls for remote and local connectors | Yes | Yes | Yes |
Enterprise deployment for the Claude desktop app | Yes | Yes | Yes |
Usage analytics | Yes | Yes | Yes |
Organization wide skills deployment | Yes | Yes | Yes |
Domain capture | No | Yes | Yes |
Role-based access | No | Yes | Yes |
System for Cross-domain Identity Management (SCIM) | No | Yes | Yes |
Audit logs | No | Yes | Yes |
Compliance API | No | Yes | Yes |
Custom data retention controls | No | Yes | Yes |
Set org instructions | Yes | Yes | Yes |
HIPAA-ready offering | No | Yes | Yes |
Inference hooks | No | Yes | Yes |
Partnership
| Features | Team | Enterprise (self-serve) | Enterprise (sales-assisted) |
|---|---|---|---|
AWS Marketplace availability | No | No | Yes |
Consultation | No | No | Yes |
Tiered incentives on committed spend | No | No | Yes |
Trials | No | No | Yes |
Customer success support at certain spend thresholds | No | No | Yes |
Payment options
| Features | Team | Enterprise (self-serve) | Enterprise (sales-assisted) |
|---|---|---|---|
Credit card | Yes | Yes | Yes |
ACH | No | Yes | Yes |
Invoicing / net terms | No | No | Yes |
Billing cycle | Monthly and annual | Annual | Annual |
Adding seats midterm | Yes | Yes | Yes |
Latest models
For workloads that need to run in the US, US-only inference is available at 1.1x pricing for input and output tokens. Learn more.
Get up to 2.5x faster speeds with fast mode for Opus 5.5 and Fable 5.2 at 2x standard pricing. Learn more.
Prompt caching pricing reflects 5-minute TTL. Learn about extended prompt caching.
Pricing for Claude Platform features
Get more out of Claude with advanced features and capabilities.