The most driven founders are problem solvers. What keeps them building on Claude is a partnership that scales with their ambitions. Watch their unscripted conversations with the Anthropic engineers deeply embedded in their work.

Featuring

  • Michael Truell

    Co-founder and CEO

Michael Truell started coding at 12 and fell in love with building without barriers. He's been chasing that feeling ever since, and Cursor exists to give it to everyone who writes code. The AI-native coding platform helps engineers and less technical builders ship quality code through agents. Two years ago, Cursor was just 15 people in a room. Now it's 700, serving over 60% of Fortune 500 companies. Cursor has worked with Anthropic for most of that run, and the two have grown alongside each other, each pushing the other forward.

“One of the things we really appreciated about Anthropic is how committed the company is to principles. It extends to how you serve customers.”

Michael Truell Co-founder and CEO

Featuring

  • Max Junestrand

    Co-founder and CEO

Legora is the AI-native operating system, where legal teams can autonomously plan, execute, review, and complete complex legal work end-to-end. Max Junestrand says one of the oldest jobs in the world is interpreting law. Today he’s approaching that role with responsibility. In an industry where prior technology changes introduced only incremental ways of working, Max is taking a strategic bet that every new model release "raises the tide" significantly. Legora's motivation is to build boats for everyone else. With Anthropic, they’re shaping what the industry can look like when the next tide comes in.

“We’re thinking a lot about how to build the boats on top of that rising tide so that our system gets better with every new model released.”

Max Junestrand Co-founder and CEO

Featuring

  • Anton Osika

    Co-founder and CEO

Anton Osika thinks moving fast and doing it right are the same job. Lovable lets anyone build software through conversation, no engineering team required. Two months after launch, millions of people were already on the platform. Anton's working thesis is that the most underrated advantage in AI is trust. Gaining trust requires craft, care, and obsession. Partnering with Anthropic has been central to that bet: dedicated people embedded in their work, building together.

“My advice to founders working with Anthropic would be to dig into a partnership, ask for help, and spend time with the team. These are humans who really care.”

Anton Osika Co-founder and CEO

Featuring

  • Michele Catasta

    President & Head of AI

At 16, Michele Catasta set out to make software open to everyone. What followed was a decade of research at Stanford and Google in training state-of-the-art models, all in service of that goal. He joined Replit as a pioneer in agentic building: the place where anyone can take an idea and build it in natural language, with no coding experience required. Over 50 million users are doing exactly that, many discovering for the first time that they have permission to build.None of it works without the right model. Replit chose Claude in early 2024 for its coding capabilities, and that decision has evolved into a partnership. Anthropic brings Replit in on early research previews, they build against what's coming, and when a new model ships, Replit ships the same day.

“To remove the barrier of entry to coding, the model makes the difference. Anthropic continues to have the best coding models on the market.”

Michele Catasta President & Head of AI

Featuring

  • Scott Wu

    Co-founder and CEO

Scott Wu was world champion of competitive programming at 17. For years he wondered whether AI would do what he could. Now he runs Cognition, the team behind the first AI software engineer. When they got early access to a new Claude model, Scott ran it against their toughest benchmark. It held up. By then, they'd spent months trading notes with the Anthropic team. After that, the partnership deepened.

“The models Anthropic built have been pretty clearly ahead of the curve. Engineers are going three, five times faster — and just shipping so much more.”

Scott Wu Co-founder and CEO

Featuring

  • Kay Zhu

    Co-founder and CTO

Kay Zhu built Genspark on a belief he's living at home: that AI should free people to follow their heart. His teenage son is studying commercial dance instead of computer science with his full support. As CTO and co-founder, Kay built Genspark to make that possible at scale with an all-in-one AI workspace for business. In a market moving this fast, anyone can build, but Kay believes the team is what makes the difference. He chose Claude for its reasoning capabilities, and found something beyond the model: a close partnership with Anthropic that let him take Genspark further than he could alone.

“With every other model, we had to predefine every step. Anthropic’s model changed everything about how we build.”

Kay Zhu Co-founder and CTO

The Claude Startups Program gives founders credits to build on the best models, community, and resources to support growth.