Claude Resources
Explore what’s new, learn the workflows, and evaluate what Claude can do for your team, all in one place.
- Article
The AI-native SDLC playbook
Claude Enterprise 2 more: Claude Code and Claude Tag - Article
The enterprise guide to securing coding agents
Claude Code - Article
Using Claude Opus 5.5 as your daily driver for knowledge work
- Article
Building always-on agents
Claude Platform - Article
How to prepare for AI-driven code modernization projects
Claude Code - Article
How Anthropic enables self-service data analytics with Claude
Claude Code - Article
How Anthropic's engineers turn ideas into AI agents
Claude Platform
Product updates

Introducing Claude Ship
Open a pull request and get back to building. Claude can now review pull requests, fix them, and approve the ones that a team's policy allows.
Learn moreWork has a new rhythm with Claude Duet
Claude Duet is now out of research preview and available in more than 150 countries for Pro, Max, Ultra, and Team plans, with no waitlist. We're working to bring it to the EEA, the UK, and Switzerland next.
Talk instead of type with Claude in more apps and languages
Dictate in almost any app on your computer, have Claude help you write, and translate conversations out loud.
Make your own phone widgets with Claude
You can now ask Claude to build custom widgets for your iPhone, iPad, or Android Home Screen. Widgets are available in beta on Pro, Max, and Ultra plans. Update the Claude app to get started.
Find and build on artifacts your coworkers share
A new Explore page helps your team find what coworkers share, plus a public page for ideas
Claude Rearview Roadmap Review: December 2026
Join the Anthropic product team for a live look back at what shipped, including what each change means for your admins and users.
Meet Claude Duet: Your Proactive Agent for Work
Work has a new rhythm. Meet Claude Duet, an app for busy professionals where Claude comes to you first as a proactive agent.
Best practices

Rethinking Claude Code best practices
Our best practices moved from the prompt to your setup. Here’s how to set up long-running sessions that are more secure, stay on task, and end up with code that passes your checks.
Learn more (opens in new tab)Best Practices for Government: Cyber Defense and Incident Response with Claude
Cyber incidents are on the rise, and defenders need to move faster than ever.
Best Practices for Government: Expanding Claude Across Your Department
You can access Claude through your cloud provider, and now you want to bring it to your teams. Where do you start?
Scheduled tasks: hand Claude the work you repeat every week
A live session with Andela on having Claude run your recurring work on a schedule while you’re away.
Register any time
Connectors: put Claude to work in the tools you use every day
A live session with Andela on connecting Claude to the email, calendar, files and chat you already use.
How to evaluate new models: four best practices from six teams
Optiver, Rogo, Deloitte, Walleye Capital, Factory, and Box on building evals from real work and finding the right balance between quality and cost.
Perspectives
Migrating the Messages API from Python to Rust
Meet the engineers behind the Python-to-Rust migration of the service that handles every Claude Messages API request. Arvin Aminpour and Bharat Mediratta discuss how they directed Claude through this large scale Rust rewrite.
How AI is being used in medical research
At the Garvan Institute of Medical Research in Sydney, scientists are working with Claude to try to understand what causes disease and turn what they learn into new medicines.
KPMG's Todd Lohr on AI when your data is also your clients' data
Todd Lohr, KPMG US Vice Chair and Head of Client Technology & Innovation, on adopting frontier AI and building safeguards at the same time, and what that means for a firm that holds its clients' most sensitive data.
A season on the farm with AI
Martina Wanis is a biologist from Vienna who grows sweet potatoes in Slovenia. This year, she took Claude along for the whole season.
Insights

The political economy of multi-agent governance
Groups of AI agents can fail together even when each one acts sensibly. We look at five classic failures of collective action, four of them observed in our own systems, and test potential mitigations drawn from the history of “multi-human systems.”
Learn more (opens in new tab)Learn Claude, step by step
Migrating the Messages API from Python to Rust
Meet the engineers behind the Python-to-Rust migration of the service that handles every Claude Messages API request. Arvin Aminpour and Bharat Mediratta discuss how they directed Claude through this large scale Rust rewrite.
Containing AI agents with honeytokens
We show how honeytokens, combined with inference hooks, can detect and stop agents that exceed their scope or escape their sandboxes.
Enterprise announcements
Introducing the reseller program for the Claude Partner Network
How T-Mobile uses Claude to reimagine the customer experience
From launching new wireless experiences to tackling complex engineering challenges in minutes, T-Mobile is using Claude to improve how it builds technology and delivers better customer experiences.
Bringing Salesforce into Claude
Sellers can now research companies, prep for calls, review pipeline, and draft CRM updates with our new Salesforce in Claude plugin.
New ways to build with Claude on AWS
Claude Managed Agents for Amazon Bedrock and Claude via AWS AI Factories give customers more choice in how they build agents and where they deploy Claude.
Coding
From Claude Code to an AI-native SDLC
In this session, Anthropic's Applied AI team shares the path we follow with enterprise engineering organizations, from first use of Claude Code to an AI-native process running in your own environment, under your own controls.
How T-Mobile uses Claude to reimagine the customer experience
From launching new wireless experiences to tackling complex engineering challenges in minutes, T-Mobile is using Claude to improve how it builds technology and delivers better customer experiences.
The path to an AI-native SDLC: where and how to start
The prerequisites and three steps for getting started: agree on targets, find your biggest bottleneck, and fix it with one team.
Rethinking Claude Code best practices
Our best practices moved from the prompt to your setup. Here’s how to set up long-running sessions that are more secure, stay on task, and end up with code that passes your checks.
Best Practices for Government: IT Modernization with Claude
Hear directly from a government technology leader on modernizing a legacy system with Claude, what they learned, and how peers can do it securely.
Knowledge work
Meet Claude Duet: Your Proactive Agent for Work
Work has a new rhythm. Meet Claude Duet, an app for busy professionals where Claude comes to you first as a proactive agent.
Talk instead of type with Claude in more apps and languages
Dictate in almost any app on your computer, have Claude help you write, and translate conversations out loud.
Advancing Claude for Microsoft 365
Introducing a model router for Claude Enterprise
Make your own phone widgets with Claude
You can now ask Claude to build custom widgets for your iPhone, iPad, or Android Home Screen. Widgets are available in beta on Pro, Max, and Ultra plans. Update the Claude app to get started.
Agents
How Anthropic secures its agents
Giving an agent real access means planning for three things: overreach, hijacking and misuse. Human approval alone won't catch all of them, so Anthropic starts from a harder assumption: any single layer can fail.
Don't let infrastructure slow down your agent build
Enterprise agent projects are rarely delayed because the agent is too hard to build. More often, they are blocked on data, access, and infrastructure.
Building Long-Running Agents for Finance with Rogo and Claude
Keep agents working while they wait for tools
The political economy of multi-agent governance
Groups of AI agents can fail together even when each one acts sensibly. We look at five classic failures of collective action, four of them observed in our own systems, and test potential mitigations drawn from the history of “multi-human systems.”
Cybersecurity
Best Practices for Government: Cyber Defense and Incident Response with Claude
Cyber incidents are on the rise, and defenders need to move faster than ever.
Claude for Security Leaders: Cyber 101 Virtual Workshop with Tenex
A hands-on workshop with Tenex for security leaders: build a Claude workflow that triages findings and assigns owners.
Giving defenders the advantage in the AI transition
Anthropic Cybersecurity Lead Michael Moore shares steps security teams can take now to defend against AI-enabled attacks, and why he thinks AI will favor defenders in the long run.
Containing AI agents with honeytokens
We show how honeytokens, combined with inference hooks, can detect and stop agents that exceed their scope or escape their sandboxes.
Verified U.S. public sector cyber defenders can now find and fix hidden vulnerabilities with Claude Mythos in AWS GovCloud
Verified U.S. public sector security teams can now use Claude Mythos 5.2, Opus 5.5, and Sonnet 5.5 for cyber defense, available in AWS GovCloud (US).
Cost and ROI
Understanding the business value of Claude Code
We share findings from the IDC study, sponsored by Anthropic, of how four enterprises use Claude Code across the software development life cycle and the value they have realized.
Claude in Microsoft Foundry: control the cost, prove the value
See how to cut Claude costs in Microsoft Foundry, track who’s spending what, and prove the ROI.
Smart reports, surveys, and pooled group budgets for Claude Enterprise
In many organizations, members have identified the unique work that Claude can unlock. The next step is expanding that work to every team.
Manage costs and demonstrate ROI for Claude Code on Google Cloud
Best practices for managing costs and measuring return on investment for Claude Code on Google Cloud.
Tokenomics on AWS: Control and optimize your Claude spend
Learn how to control and optimize Claude spend on AWS, from admin controls and default models to cost per task for API agents.
Data and analytics
Introducing Claude Whiteboards, Claude Sheets, and Claude Data
Now you can brainstorm on whiteboards, build sheets, and share data directly in Claude.
Build live dashboards and animate explainers with Claude
Claude Dashboards and Claude Motion are now in beta. Docs, Slides, and Design are out of beta and on every Claude plan, including Free.
Self-service data analytics in Slack: how Anthropic deploys Claude Tag for ad-hoc questions
Claude Code for Data Engineering
Data engineers are well acquainted with fire drills. A pipeline breaks, but no one knows why or what's impacted downstream. A…
Claude for Marketing Ops and Analytics
Two members of Anthropic's marketing team, Ian Chan and Annabel Custer, will show the Claude Cowork workflows they run every…
Financial services
Building Long-Running Agents for Finance with Rogo and Claude
JPMorganChase expands Claude Code to more employees across the firm
Claude for Financial Advisors
Financial advisors can now connect Claude to the custodians, portfolio platforms, CRMs, and planning tools they depend on, along with new skills tailored to the daily work of a financial advisor.
Claude for Financial Advisors: Your Cowork Security and Compliance Questions, Answered
Your advisors want to use Claude for Financial Advisors. Before you turn on Cowork, you need to know how client data is handled.
Inside Claude for Financial Advisors
Most advisors spend more of their week getting ready for client meetings and following up on them than sitting with clients. One…
Sales and GTM
Bringing Salesforce into Claude
Sellers can now research companies, prep for calls, review pipeline, and draft CRM updates with our new Salesforce in Claude plugin.
How an Anthropic BDR in Japan runs his day with Claude Managed Agents
How one business development representative clears his inbound queue and drafts bilingual customer emails with Claude Managed Agents and Claude Tag.
How Anthropic's sales team rebuilt inbound with Claude Managed Agents
Carl Johnson, a sales development leader at Anthropic, shares how a Claude-powered buying agent now answers most inbound customers, and how that changed the way our sales team works.
Building an AI-native revenue organization
In this guide, we share how revenue leaders can roll out Claude across a sales organization, including the setup decisions, a three-phase rollout plan, and an ROI measurement framework.
How an Anthropic field marketer uses Claude Code to send weekly personalized updates to every sales rep
Adam Ward, on Anthropic’s marketing team, shares how he uses Claude to turn one weekly sales report into a personalized Monday briefing for every account executive he supports.
Security and compliance
How Anthropic secures its agents
Giving an agent real access means planning for three things: overreach, hijacking and misuse. Human approval alone won't catch all of them, so Anthropic starts from a harder assumption: any single layer can fail.
Introducing a model router for Claude Enterprise
Claude Enterprise supports Microsoft Purview sensitivity labels (MIP)
Workload Authorization Grant: an open standard for secure agent access
Run Claude on premises via AWS AI Factories
Access Claude’s family of models in your own data center, on infrastructure built and operated by AWS.
Startups
The Claude Tag guide for startups
How leading startups use Claude Tag to ship faster and scale operations
How Curative is building a national provider network with agents on Claude
Curative’s deal-making agent negotiates 2,000+ provider contracts a week.
We’re expanding the Claude Startups program to help founders build
How Cresta turned CX expertise into an agent builder on the Claude Agent SDK
See how Cresta built Conductor, an agent that builds other agents, on the Claude Agent SDK, and how the team evaluates it with every new Claude model.
The Claude Code guide for startups
How fast-growing startups use Claude Code to ship—five operating principles drawn from interviews with more than a dozen companies.
Small business
Bringing QuickBooks Financial Platform into Claude
Intuit’s QuickBooks and Accountant Suite plugins let businesses and accountants manage their books in Claude and review changes before they're saved.
Claude for Small Business launches new workflows, integrations, and training programs
We’re releasing new Claude for Small Business workflows and integrations to help owners run and grow their business. We're also kicking off the next leg of our Claude SMB tour, with free partner webinars and community-run workshops.
What 1,000 small business owners taught us about AI
Lina Ochman, Head of U.S. SMB at Anthropic, shares what she learned during our Claude SMB Tour, and what’s next for the program.
Healthcare & life sciences
Making Claude Science easier to use and share
Researchers can now use Claude Science alongside their other projects and tools in Claude.
How Curative is building a national provider network with agents on Claude
Curative’s deal-making agent negotiates 2,000+ provider contracts a week.
How healthcare organizations use Claude Tag
How Insight Health, Tennr, and Medallion are building human-agent teams with Claude Tag.
Claude Science AMA: How to accelerate scientific discovery
A scientist's work is scattered across dozens of disconnected tools, databases, and compute environments — every transition…
Onboarding Claude Code like a new developer: Lessons from 17 years of development
The methodology that onboards new developers to MacCoss Lab's 700,000-line codebase works on Claude Code, too. Here's how Brendan MacLean, a Claude Developer Ambassador whose lab is part of our Claude for Open Source program, did it.
Law
How legal teams can get started with Claude
See how ready-to-use artifacts get your team started quickly, and how Claude works in Word and Outlook.
Introducing artifacts for legal work
Claude for Legal now includes ready-to-use artifacts for legal work that teams can adapt with their own data and connectors, and share across the business.
How ABC Legal turned every employee into a builder with Claude Managed Agents
ABC Legal transformed their organization’s AI adoption from scattered experiments to a governed fleet of specialized agents with Claude.
Working at the frontier: How Thomson Reuters builds AI for high-stakes professional work
Joel Hron, CTO at Thomson Reuters, has spent years putting AI inside products trusted by lawyers and accountants. Here is why he considers Claude Fable 5 a critical evolution in what’s possible with AI for knowledge work.
How legal teams put Claude to work
Over the last few months, in-house legal teams and firms have put Claude Cowork to work on the documents that eat the week —…
Government
Best Practices for Government: Cyber Defense and Incident Response with Claude
Cyber incidents are on the rise, and defenders need to move faster than ever.
Best Practices for Government: Expanding Claude Across Your Department
You can access Claude through your cloud provider, and now you want to bring it to your teams. Where do you start?
Best Practices for Government: IT Modernization with Claude
Hear directly from a government technology leader on modernizing a legacy system with Claude, what they learned, and how peers can do it securely.
Verified U.S. public sector cyber defenders can now find and fix hidden vulnerabilities with Claude Mythos in AWS GovCloud
Verified U.S. public sector security teams can now use Claude Mythos 5.2, Opus 5.5, and Sonnet 5.5 for cyber defense, available in AWS GovCloud (US).
Claude for Government is now generally available
Claude Code CLI and Claude for Microsoft 365 also now available in early access.
Retail & consumer goods
Engineers, agents, and Black Friday: what Shopify learned at peak
As part of our Guest Lecture Series, Farhan Thawar, VP and Head of Engineering, shares what the weekend showed about Shopify’s systems, people, and agents.
J.Crew brings its signature approach to styling to life with Claude
J.Crew's new Style Advisor uses Claude to offer a more personalized way to shop online, with complete looks instead of individual products.
Building Claude Commerce Agents
AI is rapidly changing commerce, and consumer brands and platforms are on the move to respond. In today's webinar, Ali Shazal…
Building commerce agents with Claude
Retailers running shopping agents on Claude have seen carts up to 35% larger and shoppers 60% more likely to complete a purchase.
A guide to the anatomy of effective commerce agents
The architecture, latency & cost techniques, and eval practices for agents that make it easier to buy and sell online.
Nonprofit
Claude for Nonprofits: A Staff Guide to Making Claude Useful on Day One
Most nonprofit staff on Claude open a chat, get a decent but generic answer, and go back to doing it by hand.
Claude for Nonprofits: An Admin’s Guide to Data Handling and AI Policy
For the admin in charge of your nonprofit's Claude settings: the data answers in writing, plus a one-page AI use policy.
Expanding Claude for Nonprofits
Our new Claude for Nonprofits plugin brings new skills to every verified nonprofit organization, taking on the operational work that stretches small teams across fundraising, marketing, and hiring.
Claude Corps Cohort 2: How to Become a Host Organization
A lot has changed since you applied to host Claude Corps fellows, and we want you to have what you need for what comes next.…
Claude IT Setup for Nonprofits
A working session for the person who administers Claude at your nonprofit, whether that's an IT lead, Security, or the staffer…
Education
Claude for Teachers, now available for U.S. K-12 schools and districts
Starting today, Claude for Teachers is available for U.S. K-12 schools and districts as a free Enterprise offering. This includes premium Claude capabilities like teaching skills grounded in learning science and a direct connection to academic standards in all 50 states. Claude for Teachers is free for qualifying organizations through July 30, 2028.
Anthropic’s approach to teaching and learning AI
Claude Academy gives users the educational tools they need to learn how to use AI effectively. In this post, we highlight why we’re launching it and how our own approach to teaching and learning influenced its development.
Introducing Claude for Education
Claude for Education is a version of Claude tailored for higher education institutions. It launches with Learning mode, campus-wide access at Northeastern University, the London School of Economics and Political Science, and Champlain College, and new programs for students.