
Introducing Agent Skills, a new way to build specialized agents using files and folders.
Turn your expertise, procedures, and best practices into reusable capabilities so Claude can apply them automatically, every time.
Skills give Claude details on how you want to create documents, analyze data, and automate workflows, so you get consistent outputs every time.
Package your company’s procedures, best practices, and institutional knowledge so teams work consistently and new members get expert-level results from day one.
The same skill runs across Claude.ai, Claude Code, and the API without needing to modify for each platform.
Combine skills for multi-step workflows. Claude uses what’s needed, when it’s needed—no manual selection required.
Claude comes with built-in skills for common workflows. You can add your organization’s procedures, or build your own from scratch.
Claude can handle the essentials every team needs.
Package your organization’s knowledge so everyone gets consistent results.
Create skills for how you personally work.

Introducing Agent Skills, a new way to build specialized agents using files and folders.

Best practices for building richer, more customized frontend design with Claude and Skills.

Describe what you want, and Claude generates the folder structure, formats the SKILL.md file, and bundles your resources.
---
name: internal-comms
description: A set of resources to help me write all kinds of internal communications, using the formats that my company likes to use. Claude should use this skill whenever asked to write some sort of internal communications (status reports, leadership updates, 3P updates, company newsletters, FAQs, incident reports, project updates, etc.).
license: Complete terms in LICENSE.txt
---
## When to use this skill
To write internal communications, use this skill for:
- 3P updates (Progress, Plans, Problems)
- Company newsletters
- FAQ responses
- Status reports
- Leadership updates
- Project updates
- Incident reports
## How to use this skill
To write any internal communication:
1. **Identify the communication type** from the request
2. **Load the appropriate guideline file** from the `examples/` directory:
- `examples/3p-updates.md` - For Progress/Plans/Problems team updates
- `examples/company-newsletter.md` - For company-wide newsletters
- `examples/faq-answers.md` - For answering frequently asked questions
- `examples/general-comms.md` - For anything else that doesn't explicitly match one of the above
3. **Follow the specific instructions** in that file for formatting, tone, and content gathering
If the communication type doesn't match any existing guideline, ask for clarification or more context about the desired format.
## Keywords
3P updates, company newsletter, company comms, weekly update, faqs, common questions, updates, internal comms

For developers who want full control, skills are just folders with a SKILL.md file containing instructions in Markdown. Add reference files, executable scripts, or code—whatever Claude needs to do the job.